# Individual Contributor License Agreement ("Agreement") v2.2

Thank you for your interest in the Claude for Legal project (the "Project"), owned and managed by Anthropic, PBC (the "Company"). To clarify the intellectual property license granted with Contributions from any person or entity, the Company must have on file a signed Contributor License Agreement ("CLA") from each Contributor, indicating agreement with the license terms below. This agreement is for your protection as a Contributor as well as the protection of the Company and its users. It does not change your rights to use your own Contributions for any other purpose.

You accept and agree to the following terms and conditions for Your Contributions (present and future) that you submit to the Company. In return, the Company shall not use Your Contributions in a way that is contrary to the public benefit or inconsistent with its bylaws in effect at the time of the Contribution. Except for the license granted herein to the Company and recipients of software distributed by the Company, You reserve all right, title, and interest in and to Your Contributions.

## 1. Definitions

"You" (or "Your") shall mean the copyright owner or legal entity authorized by the copyright owner that is making this Agreement with the Company. For legal entities, the entity making a Contribution and all other entities that control, are controlled by, or are under common control with that entity are considered to be a single Contributor. For the purposes of this definition, "control" means (i) the power, direct or indirect, to cause the direction or management of such entity, whether by contract or otherwise, or (ii) ownership of fifty percent (50%) or more of the outstanding shares, or (iii) beneficial ownership of such entity.

"Contribution" shall mean any original work of authorship, including any modifications or additions to an existing work, that is intentionally submitted by You to the Company for inclusion in, or documentation of, any of the products owned or managed by the Company (the "Work"). For the purposes of this definition, "submitted" means any form of electronic, verbal, or written communication sent to the Company or its representatives, including but not limited to communication on electronic mailing lists, source code control systems, and issue tracking systems that are managed by, or on behalf of, the Company for the purpose of discussing and improving the Work, but excluding communication that is conspicuously marked or otherwise designated in writing by You as "Not a Contribution."

## 2. Grant of Copyright License

Subject to the terms and conditions of this Agreement, You hereby grant to the Company and to recipients of software distributed by the Company a perpetual, worldwide, non-exclusive, no-charge, royalty-free, irrevocable copyright license to reproduce, prepare derivative works of, publicly display, publicly perform, sublicense, and distribute Your Contributions and such derivative works.

## 3. Grant of Patent License

Subject to the terms and conditions of this Agreement, You hereby grant to the Company and to recipients of software distributed by the Company a perpetual, worldwide, non-exclusive, no-charge, royalty-free, irrevocable (except as stated in this section) patent license to make, have made, use, offer to sell, sell, import, and otherwise transfer the Work, where such license applies only to those patent claims licensable by You that are necessarily infringed by Your Contribution(s) alone or by combination of Your Contribution(s) with the Work to which such Contribution(s) was submitted. If any entity institutes patent litigation against You or any other entity (including a cross-claim or counterclaim in a lawsuit) alleging that your Contribution, or the Work to which you have contributed, constitutes direct or contributory patent infringement, then any patent licenses granted to that entity under this Agreement for that Contribution or Work shall terminate as of the date such litigation is filed.

## 4. Legal Entitlement

You represent that you are legally entitled to grant the above license. If your employer(s) has rights to intellectual property that you create that includes your Contributions, you represent that you have received permission to make Contributions on behalf of that employer, that your employer has waived such rights for your Contributions to the Company, or that your employer has executed a separate Corporate CLA with the Company.

## 5. Original Creation

You represent that each of Your Contributions is Your original creation (see section 7 for submissions on behalf of others). You represent that Your Contribution submissions include complete details of any third-party license or other restriction (including, but not limited to, related patents and trademarks) of which you are personally aware and which are associated with any part of Your Contributions.

## 6. Support and Warranties

You are not expected to provide support for Your Contributions, except to the extent You desire to provide support. You may provide support for free, for a fee, or not at all. Unless required by applicable law or agreed to in writing, You provide Your Contributions on an "AS IS" BASIS, WITHOUT WARRANTIES OR CONDITIONS OF ANY KIND, either express or implied, including, without limitation, any warranties or conditions of TITLE, NON-INFRINGEMENT, MERCHANTABILITY, or FITNESS FOR A PARTICULAR PURPOSE.

## 7. Third-Party Work

Should You wish to submit work that is not Your original creation, You may submit it to the Company separately from any Contribution, identifying the complete details of its source and of any license or other restriction (including, but not limited to, related patents, trademarks, and license agreements) of which you are personally aware, and conspicuously marking the work as "Submitted on behalf of a third-party: [named here]".

## 8. Notification

You agree to notify the Company of any facts or circumstances of which you become aware that would make these representations inaccurate in any respect.
